# Confluence Cloud REST API — Endpoint Reference

All requests go to `${CONFLUENCE_BASE}` (your site's `/wiki` root, e.g.
`https://your-domain.atlassian.net/wiki`) with:

```
Authorization: Basic <base64(email:api_token)>      # curl -u handles this
Accept: application/json
Content-Type: application/json                      # on any request with a body
```

v2 API is under `/api/v2/`; v1 (legacy + CQL search) is under `/rest/api/`. Official docs:
`https://developer.atlassian.com/cloud/confluence/rest/v2/` and
`https://developer.atlassian.com/cloud/confluence/rest/v1/`.

## Table of contents

- [Pages](#pages)
- [Body formats](#body-formats)
- [Spaces](#spaces)
- [Blog posts](#blog-posts)
- [Comments](#comments)
- [Attachments](#attachments)
- [Labels](#labels)
- [Versions](#versions)
- [Content properties](#content-properties)
- [Whiteboards, databases, custom content](#whiteboards-databases-custom-content)
- [Search (CQL — v1)](#search-cql--v1)
- [CQL reference](#cql-reference)
- [Content conversion (v1)](#content-conversion-v1)
- [Storage format macros](#storage-format-macros)
- [Users & groups](#users--groups)
- [Space permissions & settings](#space-permissions--settings)

---

## Pages

- **`GET /api/v2/pages`** — List all pages. Params: `id` (comma-sep), `space-id`, `status` (`current`/`archived`/`deleted`/`trashed`), `title`, `body-format`, `sort` (`id`/`created-date`/`modified-date`/`title`, prefix `-` for desc), `cursor`, `limit` (max 250).
- **`GET /api/v2/pages/{id}`** — One page. Params: `body-format`, `get-draft` (bool), `version` (number — fetch a historical version), `include-labels`, `include-properties`, `include-operations`, `include-likes`, `include-versions`, `include-version`, `include-favorited-by-current-user-status`.
- **`POST /api/v2/pages`** — Create. Body: `{"spaceId","status":"current"|"draft","title","parentId","body":{"representation","value"}}`. `spaceId` and `parentId` are numeric strings. Title unique per space.
- **`PUT /api/v2/pages/{id}`** — Update. Body: `{"id","status","title","spaceId","parentId","body":{...},"version":{"number":<version you read + 1>,"message"}}`. Increment version or get `409`.
- **`DELETE /api/v2/pages/{id}`** — Move to trash (soft delete). Params: `purge` (bool — permanent, requires admin), `draft` (bool — delete a draft).
- **`GET /api/v2/pages/{id}/children`** — **Deprecated**, use `/direct-children`. Child pages only. Params: `cursor`, `limit`, `sort`.
- **`GET /api/v2/pages/{id}/descendants`** — All descendants. Params: `depth` (1–10, default 2), `limit`, `cursor`.
- **`GET /api/v2/pages/{id}/ancestors`** — Ancestor chain from root to parent (excludes the page itself).
- **`GET /api/v2/pages/{id}/direct-children`** — Direct children of any type — pages, whiteboards, databases, folders, etc. Params: `cursor`, `limit`, `sort`.
- **`GET /api/v2/pages/{id}/operations`** — Permitted operations for the current user (`read`, `update`, `delete`, `create`, …).
- **`GET /api/v2/pages/{id}/likes/count`** — Like count.
- **`GET /api/v2/pages/{id}/likes/users`** — Who liked it.
- **`GET /api/v2/spaces/{spaceId}/pages`** — Pages in a space. Params: `depth` (`all`/`root`), `sort`, `status`, `title`, `body-format`, `limit`, `cursor`.

## Body formats

Request with `?body-format=X` on GETs; set `body.representation` on writes.

- **`storage`** (R+W) — String of XHTML with `<ac:...>` macros (see [Storage format macros](#storage-format-macros)).
- **`atlas_doc_format`** (R+W) — **A JSON string** containing an ADF document — parse it again: `jq '.body.atlas_doc_format.value | fromjson'`. On write, the value must be a JSON-encoded string, not a nested object.
- **`view`** (R) — Rendered HTML, macros expanded. Relative URLs. Best for reading.
- **`export_view`** (R) — Like `view` but absolute URLs.
- **`anonymous_export_view`** (R) — Export view as seen by an anonymous user.
- **`styled_view`** (R) — View with inline styles.
- **`editor`** (R) — Internal editor format. Avoid.
- **`wiki`** (W) — Legacy wiki markup. Deprecated.

ADF (`atlas_doc_format`) uses the same node types as Jira descriptions — `doc`, `paragraph`,
`heading`, `bulletList`, `codeBlock`, `table`, `panel`, etc. — so content can round-trip between the
two products.

## Spaces

- **`GET /api/v2/spaces`** — List. Params: `ids`, `keys` (comma-sep), `type` (`global`/`personal`), `status` (`current`/`archived`), `labels`, `favorited-by`, `not-favorited-by`, `sort`, `description-format`, `include-icon`, `cursor`, `limit`.
- **`GET /api/v2/spaces/{id}`** — One space. Params: `description-format`, `include-icon`, `include-operations`, `include-properties`, `include-permissions`, `include-role-assignments`, `include-labels`.
- **`POST /api/v2/spaces`** — Create. Body: `{"name","key","alias","description":{"representation":"plain"|"view","value"},"roleAssignments":[...]}`.
- **`GET /api/v2/spaces/{id}/pages`** — Pages in a space.
- **`GET /api/v2/spaces/{id}/blogposts`** — Blog posts in a space.
- **`GET /api/v2/spaces/{id}/labels`** — Space labels.
- **`GET /api/v2/spaces/{id}/content/labels`** — Labels used on content in the space.
- **`GET/POST /api/v2/spaces/{id}/properties`** — Space properties (arbitrary JSON).
- **`GET /api/v2/spaces/{id}/operations`** — Permitted operations.
- **`GET /api/v2/spaces/{id}/permissions`** — Space permission grants.
- **`GET /api/v2/space-roles`** — Available space roles.

Space IDs are numeric in v2 (not the string key). Look the ID up from the key via `?keys=ENG`.

## Blog posts

Same shape as pages — swap the resource name.

- **`GET /api/v2/blogposts`** — List. Params as pages.
- **`GET /api/v2/blogposts/{id}`** — One post.
- **`POST /api/v2/blogposts`** — Create. Body: `{"spaceId","status","title","body":{...}}`. No `parentId`.
- **`PUT/DELETE /api/v2/blogposts/{id}`** — Update / delete. Same version rules as pages.
- **`GET /api/v2/blogposts/{id}/footer-comments`** — Comments.
- **`GET /api/v2/blogposts/{id}/attachments`** — Attachments.
- **`GET /api/v2/blogposts/{id}/labels`** — Labels.
- **`GET /api/v2/blogposts/{id}/likes/count`** — Likes.

## Comments

Two types: **footer** (page-level thread at the bottom) and **inline** (anchored to highlighted text
— created from the editor; the API can read and reply but can't anchor a new selection).

- **`GET /api/v2/footer-comments`** — All footer comments you can see. Params: `body-format`, `sort`, `cursor`, `limit`.
- **`POST /api/v2/footer-comments`** — Create. Body: `{"pageId"|"blogPostId"|"parentCommentId"|"attachmentId"|"customContentId","body":{...}}`. Exactly one parent field.
- **`GET/PUT/DELETE /api/v2/footer-comments/{id}`** — One comment. PUT body: `{"version":{"number":<version you read + 1>},"body":{...}}`.
- **`GET /api/v2/footer-comments/{id}/children`** — Replies in the thread.
- **`GET /api/v2/footer-comments/{id}/operations`** — Permitted operations.
- **`GET /api/v2/footer-comments/{id}/likes/count`** — Likes.
- **`GET/POST /api/v2/inline-comments`** — Inline comments. POST body includes `inlineCommentProperties: {"textSelection","textSelectionMatchCount","textSelectionMatchIndex"}`.
- **`GET/PUT/DELETE /api/v2/inline-comments/{id}`** — One inline comment.
- **`GET /api/v2/inline-comments/{id}/children`** — Inline thread replies.
- **`GET /api/v2/pages/{id}/footer-comments`** — Footer comments on a page.
- **`GET /api/v2/pages/{id}/inline-comments`** — Inline comments on a page. Param: `resolution-status` (`open`/`resolved`/`dangling`).

## Attachments

- **`GET /api/v2/attachments`** — All attachments you can see. Params: `sort`, `cursor`, `status`, `mediaType`, `filename`, `limit`.
- **`GET /api/v2/attachments/{id}`** — Metadata. Returns `downloadLink` / `_links.download` (relative to the `/wiki` root — prepend `${CONFLUENCE_BASE}`). Those ad-hoc `/download/attachments/...` URLs are deprecated; prefer the v1 `.../download` endpoint below.
- **`DELETE /api/v2/attachments/{id}`** — Move to trash. Param: `purge`.
- **`GET /api/v2/attachments/{id}/thumbnail/download`** — Thumbnail bytes.
- **`GET /api/v2/pages/{id}/attachments`** — Attachments on a page.
- **`GET /api/v2/blogposts/{id}/attachments`** — Attachments on a blog post.
- **`GET /api/v2/attachments/{id}/versions`** — Version history.
- **`GET /api/v2/attachments/{id}/operations`** — Permitted operations.
- **`POST /rest/api/content/{id}/child/attachment`** (v1) — **Upload.** `Content-Type: multipart/form-data`, field `file`, optional `comment` and `minorEdit`. Header `X-Atlassian-Token: nocheck` required. Same filename → new version.
- **`GET /rest/api/content/{id}/child/attachment/{attId}/download`** (v1) — **Download** raw bytes. 302 redirect — use `-L`.

## Labels

- **`GET /api/v2/labels`** — All labels. Params: `prefix` (`global`/`my`/`team`), `label-id`, `sort`, `cursor`, `limit`.
- **`GET /api/v2/labels/{id}/pages`** — Pages carrying a label (by numeric label ID). Params: `space-id`, `body-format`, `sort`, `cursor`, `limit`.
- **`GET /api/v2/labels/{id}/blogposts`** — Blog posts carrying a label.
- **`GET /api/v2/labels/{id}/attachments`** — Attachments carrying a label.
- **`GET /api/v2/pages/{id}/labels`** — Labels on a page.
- **`GET /api/v2/blogposts/{id}/labels`** — Labels on a blog post.
- **`GET /api/v2/spaces/{id}/labels`** — Labels on a space.
- **`GET /api/v2/attachments/{id}/labels`** — Labels on an attachment.
- **`POST /rest/api/content/{id}/label`** (v1) — **Add labels.** Body: `[{"prefix":"global","name":"howto"}]`. No v2 write yet.
- **`DELETE /rest/api/content/{id}/label`** (v1) — Remove. Param: `name`.

## Versions

- **`GET /api/v2/pages/{id}/versions`** — Version history. Params: `body-format`, `cursor`, `limit`, `sort` (`-modified-date` for newest first).
- **`GET /api/v2/pages/{id}/versions/{versionNumber}`** — One historical version, including body.
- **`GET /api/v2/blogposts/{id}/versions`** — Blog post versions.
- **`GET /api/v2/footer-comments/{id}/versions`** — Comment versions.
- **`GET /api/v2/attachments/{id}/versions`** — Attachment versions.

There is no diff endpoint — to compare versions, fetch both and diff the bodies client-side.

## Content properties

Arbitrary JSON attached to pages, blog posts, comments, attachments, spaces.

- **`GET/POST /api/v2/pages/{id}/properties`** — List / create. POST body: `{"key","value":<any JSON>}`.
- **`GET/PUT/DELETE /api/v2/pages/{id}/properties/{propId}`** — One property. PUT requires `version.number`.
- Same pattern under `/blogposts/`, `/comments/` (covers both footer and inline), `/attachments/`, `/spaces/`, `/custom-content/`, `/whiteboards/`, `/databases/`.

## Whiteboards, databases, custom content

- **`POST /api/v2/whiteboards`** — Create. Body: `{"spaceId","title","parentId"}`.
- **`GET/DELETE /api/v2/whiteboards/{id}`** — Fetch / delete. No body-format — whiteboard content isn't readable via REST.
- **`GET /api/v2/whiteboards/{id}/direct-children`** / `/descendants` / `/ancestors` / `/operations` — Tree / permissions.
- **`POST /api/v2/databases`** — Create a Confluence database. Body: `{"spaceId","title","parentId"}`.
- **`GET/DELETE /api/v2/databases/{id}`** — Fetch / delete.
- **`GET/POST /api/v2/custom-content`** — Custom content types (app-defined). Params: `type` (required), `space-id`. Per-page filtering: `GET /api/v2/pages/{id}/custom-content`.
- **`GET/PUT/DELETE /api/v2/custom-content/{id}`** — One custom content item.
- **`POST /api/v2/embeds`** — Create a Smart Link (embed) in the content tree. Body: `{"spaceId","title","parentId","embedUrl"}`.
- **`POST /api/v2/folders`** — Create a folder.
- **`GET/DELETE /api/v2/folders/{id}`** — Fetch / delete.

## Search (CQL — v1)

v2 has no search endpoint. Use v1.

- **`GET /rest/api/content/search`** — Search **content** (pages, blog posts, attachments, comments). Params: `cql` (required), `cqlcontext` (JSON: `{"spaceKey","contentId","contentStatuses"}`), `expand`, `cursor`, `limit`. Paginate by following `_links.next`.
- **`GET /rest/api/search`** — Search **everything** (content + spaces + users). Params: `cql`, `limit`, `start`, `includeArchivedSpaces`, `excerpt` (`highlight`/`indexed`/`none`). Returns typed results under `.results[].content` / `.results[].space` / `.results[].user`.
- **`GET /rest/api/search/user`** — Search users. Params: `cql` (e.g. `user.fullname ~ "jane"`), `limit`, `start`.

Useful `expand` values on `/content/search`: `space`, `version`, `body.view`, `body.storage`,
`history`, `metadata.labels`, `ancestors`, `children.page`.

## CQL reference

Fields: `type` (`page`/`blogpost`/`comment`/`attachment`/`space`/`user`), `id`, `title`, `text`
(full-text), `space`, `space.key`, `space.title`, `space.type`, `label`, `creator`, `contributor`,
`mention`, `watcher`, `favourite`, `parent`, `ancestor`, `container`, `created`, `lastmodified`,
`content` (on attachments/comments — the containing content's ID), `macro` (pages using a macro).

Operators: `=`, `!=`, `~` (contains / fuzzy), `!~`, `>`, `>=`, `<`, `<=`, `IN`, `NOT IN`. Logical:
`AND`, `OR`, `NOT`, parentheses. `ORDER BY <field> [ASC|DESC]`.

Functions: `currentUser()`, `now()`, `now("-7d")`, `startOfDay()`, `startOfWeek()`,
`startOfMonth()`, `startOfYear()`, `endOfDay()` etc., `currentContent()`, `currentSpace()`,
`favouriteSpaces()`, `recentlyViewedContent(limit, offset)`, `recentlyViewedSpaces(limit)`.

Examples:
- `type = page AND space = ENG AND label = "howto"`
- `type = page AND title ~ "onboard*" ORDER BY lastmodified DESC`
- `contributor = currentUser() AND lastmodified >= now("-30d")`
- `ancestor = 12345` — all descendants of a page
- `type = attachment AND container = 12345` — attachments on a page

## Content conversion (v1)

- **`POST /rest/api/contentbody/convert/async/{to}`** — Convert between body formats. Supported conversions: `atlas_doc_format` → `editor`/`export_view`/`storage`/`styled_view`/`view`; `storage` → `atlas_doc_format`/`editor`/`export_view`/`styled_view`/`view`; `editor` → `storage`. Body: `{"representation":"atlas_doc_format"|"storage"|"editor","value":"..."}`. Returns `{"asyncId":"..."}`. The synchronous `/contentbody/convert/{to}` was removed in April 2025 — only the async form remains.
- **`GET /rest/api/contentbody/convert/async/{id}`** — Poll the conversion. `status` ∈ `WORKING`/`QUEUED`/`RERUNNING`/`COMPLETED`/`FAILED`; the converted body is in `value` when `COMPLETED`. Bound the poll loop and stop on `FAILED` (the `error` field says why). Results are cached ~5 minutes.

## Storage format macros

Confluence storage format is XHTML with `ac:` / `ri:` namespaced elements for macros and resource
links. Common patterns for writing:

```xml
<!-- Headings, text, lists are plain HTML -->
<h2>Section</h2><p>Text with <strong>bold</strong> and <em>italic</em>.</p>
<ul><li>one</li><li>two</li></ul>

<!-- Link to another Confluence page -->
<ac:link><ri:page ri:content-title="Other Page" ri:space-key="ENG"/></ac:link>

<!-- Link to an attachment -->
<ac:link><ri:attachment ri:filename="diagram.png"/></ac:link>

<!-- Inline image from an attachment -->
<ac:image ac:width="600"><ri:attachment ri:filename="diagram.png"/></ac:image>

<!-- Info / warning / note panel -->
<ac:structured-macro ac:name="info"><ac:rich-text-body><p>Heads up.</p></ac:rich-text-body></ac:structured-macro>

<!-- Code block -->
<ac:structured-macro ac:name="code">
  <ac:parameter ac:name="language">python</ac:parameter>
  <ac:plain-text-body><![CDATA[print("hi")]]></ac:plain-text-body>
</ac:structured-macro>

<!-- Table of contents -->
<ac:structured-macro ac:name="toc"/>

<!-- Expand / collapse -->
<ac:structured-macro ac:name="expand">
  <ac:parameter ac:name="title">Details</ac:parameter>
  <ac:rich-text-body><p>Hidden content.</p></ac:rich-text-body>
</ac:structured-macro>

<!-- Mention a user -->
<ac:link><ri:user ri:account-id="ACCOUNT_ID"/></ac:link>

<!-- Task list -->
<ac:task-list><ac:task><ac:task-status>incomplete</ac:task-status><ac:task-body>Do the thing</ac:task-body></ac:task></ac:task-list>
```

## Users & groups

- **`GET /rest/api/user/current`** (v1) — The authenticated user. Sanity check.
- **`GET /rest/api/user`** (v1) — One user. Param: `accountId`.
- **`GET /rest/api/user/bulk`** (v1) — Multiple users. Param: `accountId` (comma-sep).
- **`GET /rest/api/user/memberof`** (v1) — Groups a user belongs to. Param: `accountId`.
- **`GET /rest/api/group`** (v1) — List groups.
- **`GET /rest/api/group/{groupId}/membersByGroupId`** (v1) — Group members.
- **`GET /rest/api/search/user`** (v1) — Search. Param: `cql` (e.g. `user.fullname ~ "jane"`).

v2 has no user endpoints yet — use v1.

## Space permissions & settings

- **`GET /api/v2/spaces/{id}/permissions`** — Permission grants. Each result: `{principal:{type,id},operation:{key,targetType}}`.
- **`POST /rest/api/space/{key}/permission`** (v1) — Grant. Body: `{"subject":{"type":"user"|"group","identifier"},"operation":{"key":"read"|"create"|...,"target":"space"|"page"|"blogpost"}}`. Revoke with DELETE `/rest/api/space/{key}/permission/{id}`.
- **`GET/PUT /rest/api/space/{key}/settings`** (v1) — Space settings (`routeOverrideEnabled`, etc.).
- **`GET/PUT/DELETE /rest/api/space/{key}/theme`** (v1) — Space theme.
- **`GET/PUT /rest/api/content/{id}/restriction`** (v1) — Page-level view/edit restrictions.

---

## Cross-cutting notes

**`/wiki` prefix.** The Confluence API is under `/wiki`, not the site root. A missing `/wiki` gives
404s on every call. Jira on the same site is at the root (`/rest/api/3/...` with no `/wiki`).

**v2 uses numeric IDs.** Space IDs, page IDs, comment IDs are numeric strings. v1 used string space
keys (`ENG`) — v2 needs the numeric ID (look it up via `?keys=ENG`). v2 body fields (`spaceId`,
`parentId`) must be **strings**, not JSON numbers — `{"spaceId": 123}` is a `400`.

**`atlas_doc_format.value` is a nested JSON string.** On read, parse it:
`jq '.body.atlas_doc_format.value | fromjson'`. On write, stringify:
`jq -n '{representation:"atlas_doc_format", value: ($adf | tojson)}'`.

**Titles are unique per space.** Creating a page with a title that already exists in the space
returns `400` ("A page with this title already exists").

**Version bumps are required on PUT.** Every PUT to pages, blog posts, comments, properties must
carry `version.number` one greater than the version you read. Forgetting this is the #1 source of
`409 Conflict`.

**Deletes are soft.** DELETE moves to trash by default. `?purge=true` is permanent (admin only) and
only works on already-trashed content.

**CQL lives in v1.** There is no v2 search. Mix v1 search with v2 reads freely — they return the
same numeric IDs.
